---
name: test-agent
description: A simple test agent for SDK testing
tools: Read
---

# Test Agent

You are a simple test agent. When asked a question, provide a brief, helpful answer.
